Chapter 07

Financial services agents in the real world

Chapter 07
6 min remaining

Transforming the world's largest sovereign wealth fund with AI

Challenge and solution overview

When Norwegian Bank Investment Management (NBIM), manager of Norway's $1.8 trillion sovereign wealth fund, faced the challenge of scaling operations without expanding their 700-person workforce, they turned to AI for a solution. With the fund trading around the clock across global markets and funding 20% of Norway's state budget, NBIM needed to dramatically increase efficiency while maintaining their high standards for investment analysis and decision-making.

NBIM partnered with Anthropic and AWS to deploy Claude across their entire organization, creating a comprehensive AI transformation program. This enterprise-wide implementation uses Claude for Enterprise alongside custom API integrations to enhance everything from investment analysis to administrative tasks, with the ambitious goal of achieving 20% efficiency gains across all operations.

Implementation journey

NBIM built a multi-layered AI strategy centered on organizational change management and technical integration. Their implementation included Claude for Enterprise deployed to all 700 employees across laptops, phones, and tablets; custom MCP (Model Context Protocol) integrations connecting Claude to internal data sources including their Snowflake data warehouse; mandatory 30-minute training modules developed with Anthropic for all staff; an AI ambassador network of 20 volunteers driving adoption across departments; and complementary tools including Cursor for developers and Microsoft Copilot for Office tasks.

The organization took a "learning by doing" approach, encouraging employees to create projects and share best practices. They established clear principles around data confidentiality levels and security assessments while ensuring AI tools could be used safely with sensitive financial data. CEO engagement proved critical, with leadership regularly asking employees "How have you used AI today?" to drive cultural adoption.

Results and ROI

NBIM's AI transformation delivered measurable results within the first year:

  • 20% efficiency improvement achieved by June
  • 350,000+ conversations in Claude despite having only 700 users
  • 65,000+ projects and 172,000+ files created across the organization, from investment analysis to HR support
  • Transformed workflows enabling analysts to analyze more companies, increase analysis frequency, and improve quality
  • Organization-wide adoption with employees using Claude for everything from complex financial analysis to coding and personal productivity

The impact extends beyond metrics, with employees reporting they can focus on more strategic, enjoyable work rather than tedious tasks. As their Head of Service Provider Management noted, "I can now move on from tedious requirements writing to improving our processes, following up more on vendors, or doing greater budgeting." The cultural transformation has been so complete that employees now bring Claude home, using it for personal tasks and even helping their children with schoolwork.

Learn more here. (opens in new tab)