Better together: How Anthropic and AWS power autonomous AI agents
Chapter 03Building AI agents for financial services requires exceptional precision and accountability. Your agents need to understand complex regulations, handle sensitive data securely, and explain every decision they make. One wrong calculation or data breach can trigger serious consequences.
This is why leading financial institutions are turning to Claude (opens in new tab), Anthropic's family of advanced AI models known for their industry-leading coding and reasoning capabilities, nuanced understanding, and unwavering emphasis on safety and reliability. Claude doesn't just process data; it understands context, maintains consistency across complex workflows, and provides the explainability that regulators demand.
Deployed through Amazon Bedrock, AWS's fully managed service that delivers enterprise grade security, privacy and responsible AI capabilities, Claude becomes even more powerful. Bedrock eliminates the infrastructure complexity that typically slows innovation, while providing the robust governance controls and compliance frameworks that financial services require.
In this section, we'll share core capabilities of Claude and Amazon Bedrock, as well as additional services and solutions that support agentic development on AWS, including:
- Anthropic's Financial Analysis Solution (FAS) for building custom financial services agents
- Model Context Protocol (MCP) for providing agents with secure access to relevant data and tools
- Strands Agents SDK (opens in new tab) for building and running agents with minimal code
- Amazon Bedrock AgentCore (opens in new tab) IaaS for deploying and operating agents at scale
Together, Claude in Amazon Bedrock represents more than just technology. It's a complete solution that enables financial institutions to build powerful, safe agents at scale without compromising on the security, compliance, and reliability that define trust in financial services.
Choose the right Claude model for your needs
The Claude family offers a range of models to match different financial services use cases and performance requirements:
Claude Haiku models provide lightning-fast responses for high-volume, cost-sensitive applications like customer support and document processing.
Claude Sonnet models balance strong performance with efficiency, making it ideal for complex tasks like financial analysis and risk assessment.
Claude Opus models deliver maximum intelligence for the most demanding applications requiring deep reasoning and comprehensive analysis.
At the core of Claude's design is a commitment to transparency and trustworthiness, critical requirements for financial services where decisions must be auditable, compliant, and aligned with regulatory standards.
Building trust with explainable AI
Your stakeholders need to trust AI decisions. Claude's Constitutional AI framework (opens in new tab) ensures every decision can be explained and audited. With SOC 2 Type II certification and a guarantee that your data never trains the model, you can deploy AI without compromising security or intellectual property.
Achieve superior financial reasoning and analysis
Claude's reasoning capabilities set it apart in the complex world of financial analysis, where nuanced understanding can mean the difference between profit and loss. Claude Opus 4.1 demonstrates top performance (opens in new tab) on the Finance Agent Benchmark, outperforming competitors on critical financial reasoning tasks, from analyzing earnings transcripts to building complex valuation models.
Deploy Claude at enterprise-scale with Amazon Bedrock
For financial institutions seeking to harness Claude's capabilities while maintaining enterprise-grade security, performance, and integration with existing infrastructure, Bedrock emerges as the purpose-built platform that bridges cutting-edge AI with the stringent demands of financial services.
Ensure security and meet compliance requirements
Bedrock keeps your data within your secure AWS environment. Your information never leaves your control or gets used to train models. With private endpoints in your VPC, you can connect Claude to internal systems while maintaining complete isolation—critical for sensitive use cases like anti-money laundering analysis.
Scale seamlessly and optimize performance
Amazon Bedrock also transforms how financial institutions deploy and manage AI models like Claude at scale, eliminating the complexity of infrastructure management while delivering consistent, high-performance AI inference.
Accelerate financial analysis with Anthropic's Financial Analysis Solution
In addition to using Claude in Bedrock, financial institutions can leverage Anthropic's Financial Analysis Solution (opens in new tab) (FAS) as a production-ready foundation for building AI agents specifically geared towards financial services use cases. FAS accelerates agent development through pre-built integrations with over 10 critical financial data providers:
- Market intelligence: Direct connections to FactSet, S&P Capital IQ, and other data sets enable agents to access real-time market data, corporate fundamentals, and historical analytics without custom API development.
- Deal and company data: Integrations with Daloopa, Morningstar, and PitchBook allow agents to automatically pull deal comparables, financial metrics, and industry benchmarks for due diligence workflows.
- Enterprise analytics: Native connections to Databricks, Snowflake, and Box ensure agents can seamlessly access proprietary data lakes, financial models, and internal research.
Beyond connectivity, the solution equips financial agents with specialized tools:
- Native Office Integration: Agents can directly manipulate Excel models and generate PowerPoint presentations, eliminating manual data transfer between AI insights and deliverables
- Agentic Research Workflows: Pre-configured patterns for equity research, credit analysis, and portfolio optimization that combine web search, document analysis, and quantitative modeling
- Financial Prompt Library: Battle-tested prompts for DCF modeling, comparable analysis, earnings interpretation, and risk assessment that encode best practices from leading financial institutions
Provide contextual awareness with Model Context Protocol
Another technology financial services organizations can use to build autonomous AI agents is Model Context Protocol (MCP) (opens in new tab), an open framework developed by Anthropic that enables financial agents to connect and interact with external tools, applications, and data sources.
MCP's true power emerges when orchestrating multiple specialized agents into collaborative intelligence networks. Financial institutions can create agent teams where each member brings specific expertise.
Consider a private equity due diligence workflow:
- Market Analysis Agent connects to a FactSet MCP server to gather sector trends and comparable transactions
- Financial Modeling Agent accesses internal data warehouses through enterprise MCP servers to build valuation models
- Risk Assessment Agent queries compliance databases and regulatory feeds to identify potential issues
- Synthesis Agent aggregates insights from all specialists to generate investment committee materials
Build flexible agentic systems with Strands Agents
Strands Agents is an open source SDK that accelerates how financial teams can build Claude-powered autonomous AI agents by eliminating boilerplate code and focusing on business logic. Its model-driven architecture particularly suits financial analysis where requirements evolve rapidly with market conditions.
This simplicity enables financial teams to iterate rapidly, adjusting agent behavior for new regulations, market conditions, or investment strategies without rebuilding infrastructure.
Deploy agents in production with Amazon Bedrock AgentCore
Amazon Bedrock AgentCore (opens in new tab) provides purpose-built services and tools to handle dynamic agent workloads, offering capabilities like secure identity management, memory, code interpretation, web automation, gateway and observability, all working together to eliminate the need to manage complex agent infrastructure.
While complete session isolation ensures that agents handling different clients' data never intersect, integration with existing identity providers enables automated permission management aligned with institutional access controls.