Chapter 08
Getting started
Chapter 082 min remaining
Throughout this guide, we've shown how teams like yours are using AI agents to solve real problems—automating painful workflows, delighting customers, and staying ahead of compliance requirements. The combination of Claude's intelligence and AWS's infrastructure gives you everything needed to join them.
The future belongs to teams that start building today.
Ready to move from endless planning to agents that ship?
Contact Anthropic at sales@anthropic.com (opens in new tab) or AWS Financial Services (opens in new tab).
Learn more: https://claude.com/solutions/financial-services (opens in new tab)
Resources to get started
- Anthropic Documentation: Complete guides at docs.anthropic.com (opens in new tab)
- Anthropic Academy: Level up your team at academy.anthropic.com (opens in new tab)
- Building effective agents: Engineering best practices at anthropic.com/research/building-effective-agents (opens in new tab)
- AWS Financial Services: Latest innovations at aws.amazon.com/blogs/industries/category/industries/financial-services/ (opens in new tab)
- Amazon Bedrock: Deployment guides at docs.aws.amazon.com/bedrock/ (opens in new tab)